3 min read

Foreword: The evolution of AI at work

3 min read
35 min remaining

You lead a team that doesn't write code. The work is contracts, decks, financial models, pipeline reviews, regulatory filings, executive reports. AI has been on every board agenda for two years and while engineers at your company are power users, most of your organization still uses it like a chatbot: ask a question, get an answer, go do the work yourself.

The employees seeing real results are the ones that embed AI into how work actually gets done. That means using AI that reads the same spreadsheets your analysts read, drafting against the same templates your legal team uses, and updating the same CRM your reps live in, then handing back finished work rather than suggestions.

The trajectory has been fast. In 2024, using AI at work meant interfacing with a chat window. In 2025, Claude Code (opens in new tab) put an agent at the command line and developers started delegating hours of work at a time. In 2026, Claude Cowork (opens in new tab) brings that same capability to the desktop for everyone else at your company: the analysts, lawyers, account executives, product managers, marketers, and more. And with plugins (opens in new tab), skills (opens in new tab), and commands (opens in new tab), Claude becomes even more customizable and capable.

The evolution of AI at work: from Claude in 2023 to Claude Code in 2025 to Claude Cowork in 2026
YearProductWhat it enables
2023ClaudeCollaborate with Claude. Ask questions, get answers.
2025Claude CodeBuild with Claude. Accelerate development cycles and ship faster.
2026Claude CoworkDelegate to Claude. Connects to your desktop and files for end-to-end task completion.

This guide walks through how to deploy Claude Cowork (opens in new tab) across a business function: where to start, how to structure a pilot, and best practices for scaling what works. The examples come from Anthropic's own finance, legal, sales, and product teams, alongside customers running Claude Cowork in production, including Thomson Reuters, Zapier, and Jamf.

While the use cases are specific to Anthropic and other enterprises, the best practices and patterns are not. We hope you find these lessons learned and best practices applicable to your own workflows.