5 min read

Getting started with Claude Cowork

5 min read
22 min remaining

Every function has work that is high-volume, information-dense, and process-driven, and that's exactly the shape of work office agents like Claude Cowork are good at. We suggest teams start with a pilot, evaluate the results, and scale from there.

In levels terms, the goal of this phase is modest: get a handful of people from Level 0 (asking Claude questions) to Level 1 (handing Claude a real folder of work and getting a finished deliverable back). You're not building skills or plugins yet; you're finding the two or three workflows where a Level 1 win is obvious enough that the people who experience it will want to encode it.

Choosing your first use case

Good pilot candidates fall into one or a few of these categories:

  • High volume, high repetition. Work that happens dozens of times a week and follows a knowable pattern, like meeting prep docs or data pulls.
  • Information-dense synthesis. Anywhere a human is spending time being the integration layer between systems, including pipeline reviews, regulatory monitoring, and quarterly financial reports.
  • Bottleneck-creating work. Speeding up cross-functional work (i.e., legal reviews of marketing blogs or creative briefs) doesn't save one person time; it unblocks everyone downstream.
  • Expertise-dependent but process-driven. Business reviews, specialized recruiting screens, or product briefs–in other words, the work only your best people do well today, because they've internalized a process nobody wrote down–fit the bill. This category pays back the most: encode that process in a skill and everyone on the team inherits it.

If you don't know where to start, ask Claude. Point Claude Cowork at your department's recent intake, whether that's tickets, requests, email volume, or whatever system holds the queue, and ask it to categorize the work and tell you where the time goes. This is itself a Level 1 task, and a useful one: Anthropic's Legal team did exactly this with 742 Jira tickets and the analysis reshaped how they structure intake. (Jump ahead to learn more about this use case.)

Structure your evaluation

Before you pilot, run the security review. Claude Cowork reads local files and connects to enterprise systems; your security team will want to understand the data boundaries, the connector permission model, and the auditability options. OpenTelemetry support lets admins export usage and tool activity to Datadog, Splunk, or whatever backend you run. Get this done before users are waiting on it.

Pilot with two or three champion teams rather than one. A single team gives you one data point, but a handful gives you enough to separate the pattern from the team. Pick teams with a motivated lead who's already experimenting with AI. They'll surface the real use cases faster than a top-down mandate will.

Define success before you start among relevant stakeholders. "Hours saved per week" is measurable. "Transformation" is not.

Provision plugins at the admin level. When individuals adopt AI tools without oversight you get shadow AI: dozens of private workflows nobody can see, audit, or improve. Admin-provisioned plugins mean consistency across teams, security controls from the first user, and a single place to push updates when you improve a workflow.

Starting points by function

Each of these is a Level 1 entry point: a single, real deliverable Claude produces against your actual files and systems. They're chosen because they convert quickly into Level 2 skills once a team has run them a few times by hand.

First Claude Cowork use cases and success measures by function
FunctionFirst use caseWhat you'd measure
LegalNDA review and redline against your playbookReview turnaround time; queue depth
FinanceVariance analysis with root-cause commentaryTime from close to narrative; analyst hours per cycle
SalesPre-call research and brief generationPrep time per call; rep-reported confidence
ProductPRD drafting from customer feedback and analyticsTime to first reviewable draft
HRPerformance review drafting from rubric and manager notesCycle completion rate; manager time per review
MarketingCampaign brief to asset draft against brand guidelinesConcept-to-review time; rounds of revision

Jamf: A custom app in 45 minutes, without the engineers

Jamf's (opens in new tab) performance review process lives in a spreadsheet most organizations would recognize: seven competency facets, branching logic by level and role, and a structure that makes perfect sense to the HR team and almost nobody else. The usual path to making something like that usable is a quarter of engineering time and a custom internal app.

Jamf built it as a Claude Cowork skill instead. The skill turns the spreadsheet into a guided, interactive experience: it asks the manager the right questions, applies the right rubric for the role, and produces the review.

It's also a clean illustration of the Level 1 to Level 2 jump. The HR team had run the review process by hand against the spreadsheet enough times to know exactly what "good" looked like. Encoding it as a skill took 45 minutes because the workflow was already proven; the skill just made it repeatable.

“We built a skill that turns a complex performance review spreadsheet, seven competency facets, branching logic by level and role, into a guided, interactive experience in Claude Cowork. What would have required a team of engineers building a custom React app, Claude Cowork delivered in 45 minutes. And it's more adaptive than anything we would have built.”
Matt BenyoDirector of AI Initiatives, Jamf