9 min read

How teams at Anthropic use Claude Cowork

9 min read
11 min remaining

Four teams at Anthropic, four archetypes of knowledge work: data-heavy (finance), document-heavy (legal), relationship-heavy (sales), cross-functional (product). Each followed the same pattern: start with a specific pain point, build a plugin, iterate. Read another way, each climbed the same five levels, just against different work. Here's how employees at Anthropic use Claude Cowork, with patterns and best practices applicable to your own organizations.

Finance and strategy

The problem

Financial analysis at Anthropic requires deep knowledge of data warehouse schemas, complex SQL, and front-end engineering cycles the team didn't have. Dashboard builds took weeks. Alerts surfaced raw metrics with no context: "revenue down 3%" instead of "revenue down 3% driven by a dip in APAC enterprise renewals." The institutional knowledge of which tables to query and how to interpret them lived in two or three people's heads.

The approach

The team's first step was connecting Claude Cowork to the data warehouse via MCP and asking ad-hoc questions against live data. The jump to building skills was encoding the four queries they kept re-running as skills: an insight agent for ad-hoc questions, a financial statements skill that produces standard reports, a variance analysis skill that explains deltas rather than only flagging them, and a dashboard builder that generates interactive HTML dashboards from a description of what you want to see.

The true unlock, however, came when they shipped a company-wide data skill anyone at Anthropic can install. It knows the schema, the naming conventions, and the quirks of the tables so that a PM or a sales manager can ask a question of the warehouse without knowing SQL or which of seventeen tables has the number they need.

The impact

Development velocity moved from weeks to hours. Non-technical team members build interactive dashboards without filing a ticket. One account executive built a book-of-business dashboard, credit usage, per-account ARR, momentum indicators, drill-downs, that he uses multiple times a day. His manager now uses it to look across every rep on her team.

Alerts got useful, too. When a metric moves, Claude pulls the context and surfaces the likely driver alongside the number. The conversation moves from "what happened"? to "what do we do about it?"

The problem

Legal is information-dense, high-stakes, and chronically bottlenecked. Throughput work, including regulatory monitoring across jurisdictions, internal comms, and ticket triage, consumed hours better spent on judgment calls and complex legal questions. Before Claude, the team's institutional knowledge lived in memos, risk frameworks, and a policy wiki most people hadn't read in full.

The approach

The team built the Legal plugin in an afternoon, not by coding anything, but by pointing Claude at their actual work product: the memos, the risk frameworks, the policy docs. The plugin is markdown files that tell Claude how Anthropic's legal team thinks about risk, reviews launches, and structures advice.

As Pike describes it, the project is recursive: he used Claude to build the plugin, and now uses the plugin every day to do his actual job. The plugin is open-source on GitHub (opens in new tab) alongside the other knowledge-work plugins, because there's nothing proprietary about it. It's system instructions, not case law.

Legal is the clearest example in the company of skipping rungs of the Claude Cowork adoption ladder. Because the team's process was already written down in memos and frameworks, Pike could "here's our policy folder, draft this launch review" to a department plugin in a single afternoon.

The impact

The Anthropic legal team saw the immediate returns when adopting Claude Cowork. Regulatory monitoring across dozens of jurisdictions went from reading everything and hoping you catch what matters to reading what Claude flagged and deciding. The team reads what's material instead of triaging the full feed.

Biweekly legal updates for the executive team used to take the better part of a day to compile. Now they take a fraction of that, because Claude does the synthesis across intake tickets, Slack threads, and matter status before anyone opens a doc.

And the team pointed Claude at 742 Jira tickets, the full legal intake backlog, and asked what the work actually looked like. The analysis reshaped how the team structures intake: which categories can be templated, which need a human from the start, and where the queue was backing up and why.

The plugin is generic out of the box and gets good when customized. The version Anthropic Legal runs internally has the team's playbooks, risk frameworks, and what they call the Legal Constitution baked in.

Sales

The problem

Reps spent more time documenting work than doing it. The context for any given account lives in Salesforce, email, Gong recordings, Slack, and somebody's memory, and before every call, someone has to reassemble it. Thirty minutes of prep for a call you might get fifteen minutes of useful conversation out of, multiplied across a book of hundreds of accounts.

The approach

The sales plugin encodes how the team's best sellers work as five skills: a morning briefing that organizes the day, call prep that pulls the full account context into one brief, post-call follow-up that drafts the email and updates the opportunity, competitive intelligence that tracks what's moving in the market, and asset creation that generates custom collateral on demand.

These Claude Cowork-powered systems surface information to the rep rather than requiring the rep to go find it.

The impact

The morning briefing organizes the day in about two minutes: today's calls, which deals need attention, what changed overnight. Call prep that took thirty minutes of manual research happens in the background while you're on the previous call.

One rep built a skill that auto-updates Salesforce opportunities after calls: Claude takes the call context, fills in every required field, and writes the description, use cases, notes, and next steps, formatted the way he wants them. He started with a validation step on every update. After enough manual checks confirmed Claude was getting it right, he removed the validation and lets it run. That progression, run it supervised, then run it scheduled, is the Level 2 to Level 3 move, and it saves hours per week.

Another Sales team hack? For ticket filing, copy a customer Slack thread into Claude Cowork, ask it to summarize, create the ticket, and post it to the finance-tickets channel after approval. Thirty seconds versus three to five minutes. A teammate used Claude Cowork to bulk-correct a field that was wrong across hundreds of Salesforce records, the kind of fix that would otherwise be a painful manual afternoon or a ticket to ops.

Product management

The problem

Product management work spans dozens of activities daily and most of it happens in meetings. The failure mode is things slipping through the cracks: a decision made in a meeting that nobody wrote down, a customer insight from a sales call that never made it into the PRD. Before Claude Cowork, Claude couldn't help with the core PM work, strategy, roadmaps, PRDs, because it lacked the organizational context to say anything useful.

The approach

The biggest unlock for PMs was plugin stacking. Rather than one PM plugin, the team layers several: the productivity plugin for personal context and calendar, the data plugin for live analytics, the sales plugin for customer insights from calls and tickets, and the product plugin for PRD structure and roadmap methodology.

Individually, each plugin is useful. Stacked, Claude has org context, real usage data, actual customer quotes, and a framework for turning all of it into a PRD, at the same time, in the same session.

The impact

PRDs get written from real data and customer context rather than generic templates. Claude pulls the usage numbers, surfaces the relevant customer feedback, and drafts against the team's PRD structure. The PM's job shifts from gathering to deciding.

The compounding effect of layering plugins is worth noting. Each plugin is useful on its own. Together they're more than the sum, because the context from one informs the others: a customer complaint from the sales plugin shapes the priority call in the product plugin, grounded in the usage data from the data plugin.