2 min read

A maturity model: Claude Cowork in five levels

2 min read
24 min remaining

The most common question we hear from new teams exploring Claude Cowork is some version of "where do I even start?" The most useful answer we've found is to think of Claude Cowork adoption as a ladder. Each rung builds on the one below it, and nobody is expected to jump straight to the top. See our suggested step-by-step "ladder" of adoption, below:

The five levels of Claude Cowork adoption
LevelsWhat it looks likeExample
Level 0Use Cowork as a chat Q&A. Connect Slack or Drive, ask a question, get an answer."Summarize what was decided in #project-atlas this week."
Level 1Building something. Claude reads your files and connects to your tools to create something new: a deck, an email, a spreadsheet, a diagram. Your data and systems are your oyster."Here's the deal folder. Draft an investment memo."
Level 2Turn it into a skill. One markdown file runs the same task the same way every time.A /variance-analysis skill that knows your tables, your thresholds, and your CFO's preferred format.
Level 3Bundle skills, build your own, and schedule them to run on their own. Have the skill return analysis or run a daily workflow.A morning briefing that fires at 7:30am, pulling calendar, pipeline, and overnight Slack into one page.
Level 4Create a plugin for every department. Sales, Legal, Finance, Marketing each run a curated, admin-provisioned bundle.Anthropic's Legal plugin: intake triage, regulatory monitoring, and exec updates, encoded once and shared with the whole team.

Chat is everyone's Level 0. Claude Cowork is where Levels 1 through 4 happen for knowledge work, and Code is where the same progression happens for engineering. Level 0 is where almost everyone is today, and it's a perfectly fine place to be on day one. The job of a deployment is to get every user one level higher than they are now and to make sure the path upward is paved; nobody needs to reach Level 4 in the first month.

The rest of this guide is organized around exactly that: Section 3 covers getting teams from Level 0 to Level 1, Section 4 covers moving the organization from Level 1 to Level 4, and Section 5 shows what Level 4 looks like in practice across four Anthropic teams.

Thomson Reuters: Moving judgment up the stack

Thomson Reuters piloted Claude Cowork with Claude Enterprise across teams that don't typically build software. The pattern they saw: non-developers moving further into automation and light prototyping using documents and data they already work with every day. The skeptics converted not after a demo but after a couple hours of running real workflows.

“Claude Cowork helps teams do work at a scale that was hard to justify before. The human role becomes validation, refinement, and decision-making. Not repetitive rework.”
Joel HronCTO, Thomson Reuters